# Phase 1 — Enumeration

## When

`progress.json` doesn't exist OR `current_phase == "enumeration"`.

## Objective

Find ALL potential competitors for the subject asset. Be exhaustive — it's
better to include too many than to miss a key competitor.

## Subject asset

Start by profiling the subject asset from sources: company, target, mechanism,
stage in the indication and region, key clinical data and any stated
development timeline. Tiering and every later comparison depend on this, so
don't fill it in from memory. If it can't be identified, stop and ask the user. On an unattended run, say why in
`iteration_notes` in `progress.json` and end the run.

## Target information

For each competitor, capture:

- Drug name (generic and brand if applicable)
- Company/sponsor
- Target and mechanism class
- Development stage in the subject asset's indication and the region it
  applies to, with its source. Record a higher stage in another indication or
  region separately, so that a drug marketed elsewhere but in Phase II here
  reads as Phase II
- Category (`same_target`, `target_specific_soc`, `baseline_soc`,
  `adjacent_mechanism`, `other_pipeline`, `withdrawn_failed`)

## Stopping condition

**Search until saturation, within the budget in SKILL.md.** You're done when
additional searches stop yielding new competitors, or when enumeration has used
its share of the budget. In the second case, note in `anomaly_flags` which of
the strategies below were not tried. Saturation means:

1. You've tried multiple search strategies:
   - Trial registry search by indication (paged through all results)
   - ChEMBL target and drug search by subject's target AND related pathway
     targets
   - Web search for competitive landscape overviews
   - Web search for treatment guidelines (to find SOC)
   - Sponsor searches for known players in the space

2. Cross-validation searches return no new names:
   - "[indication] competitive landscape [current year]" → no new drugs
   - "[target] pipeline" → no new programs
   - Names from web results already in your list

3. You've captured competitors across the full landscape:
   - Same target (direct competitors)
   - Same mechanism class (target-specific SOC)
   - Different mechanisms, same patients (baseline SOC, adjacent)
   - Pipeline across stages (Phase I/II/III)
   - Withdrawn, discontinued or failed programs (`withdrawn_failed`)
   - Programs run or approved only outside the US, and programs from private
     companies and academic sponsors

If you find new competitors, keep searching. If searches return only drugs
you've already listed, you've reached saturation.

## Tools guidance

**Licensed data**, where the user has it, is the preferred starting point for
pipeline and competitor data.

**Trial registry** (primary source):

- Search by indication to get the indication-wide pipeline
- Filter by intervention for SOC drugs
- Search by sponsor for known players' programs in the space
- Page through results to get complete lists

**Beyond ClinicalTrials.gov** (programs a US-centered search misses):

- Other registries: the WHO ICTRP search portal, which pools national and
  regional registries, then the EU's CTIS, China's CDE drug trial platform
  (chinadrugtrials.org.cn) and ChiCTR, or Japan's jRCT
- Products approved only outside the US: check EMA, Japan's PMDA and China's
  NMPA, or the sponsor's own announcement
- Private companies and academic sponsors: these often have no public
  filings, so look at conference abstracts, sponsor pipeline pages and recent
  review articles
- Licensed and partnered programs: the same molecule can carry a different
  code name and sponsor in each region. Record these as `aliases` so that it
  is counted once
- Generics and biosimilars of the SOC that could arrive before the subject
  asset's likely launch

Reach these sites through a search and use the address it returns; don't build
URLs for them. If one can't be reached or read, note it in `anomaly_flags`, so
that it shows in the report's Gaps, and don't count it as searched.

**ChEMBL** (target/mechanism enumeration):

- Target search by subject's target AND pathway targets
- Drug and mechanism lookups to identify same-target programs and mechanism
  class
- Compound search for known SOC molecules

**Web search** (gap filling):

- "[indication] discontinued program" and "[target] trial terminated" for
  withdrawn and failed programs
- "[indication] competitive landscape" for overview
- "[indication] treatment guidelines" for SOC identification
- "[target] inhibitor pipeline" for same-target programs
- "[indication] phase 3 pipeline [current year]" for recent entrants

## Threat levels

Assign threat level to each competitor (1=highest priority for research). If a
competitor fits more than one level, use the highest one its target, mechanism
class or stage reaches, but "ahead of the subject asset" applies only to
programs with the same target or mechanism class. Withdrawn, discontinued or
failed programs are the exception: they are never Level 1, whatever their
target or stage, and follow the rule under Level 4:

**Level 1** (direct threats — must research exhaustively):

- Same target programs that are still active, at any stage
- Target-specific SOC (marketed competitors with same mechanism)
- Phase III programs, and programs under regulatory review, in the indication
- Drugs approved in the indication and in current use that a patient could get
  instead of the subject asset, whatever their mechanism. Count approved
  biosimilars and generics with their originator, not separately. Older
  generics that patients usually try first are the exception, unless they
  share the subject asset's target or mechanism: see Baseline SOC under
  Level 2.
- Same target or mechanism class programs ahead of the subject asset

**Level 2** (important context — moderate research):

- Phase II programs
- Adjacent mechanism programs (Phase II+)
- Baseline SOC therapies: treatments the subject asset would be added to or
  used after, such as methotrexate in rheumatoid arthritis, and approved drugs
  now little used. Older generics that patients usually try before newer drugs,
  such as modafinil in narcolepsy or allopurinol in gout, stay here even if
  they are also an alternative, unless they share the subject asset's target
  or mechanism. Then they are Level 1 as target-specific SOC, such as
  allopurinol for a new xanthine oxidase inhibitor. Any other drug in current
  use that is also an alternative to the subject asset is Level 1.

**Level 3** (awareness — brief coverage):

- Phase I programs (non-same-target)
- Early adjacent mechanism programs

**Level 4** (catalog only — list but minimal research):

- Preclinical programs (other than same target)
- Withdrawn or failed programs, unless their failure bears directly on the
  subject asset (then Level 2)

## Outputs

1. Create `<workdir>/waypoints` directory
2. Write `waypoints/enumeration.json` with all competitors (schema in
   `waypoint-schemas.md`)
3. **Checkpoint with user** before proceeding to Phase 2
4. Once the user continues, update `waypoints/progress.json`:
   `current_phase="research"`
