# Phase 2 — Research

## When

`current_phase == "research"`.

## Objective

Gather detailed information for each competitor, with subagents as SKILL.md
sets out. Focus depth on threat level — Level 1 gets
exhaustive coverage, Level 4 gets minimal.

## Target information

**Subject asset** (at Level 1 depth, for its row in the main table):

- Efficacy with SPECIFIC NUMBERS for each reported trial, with the
  population, line of therapy and comparator
- Safety with INCIDENCE RATES
- Dosing and route (dose, frequency, route of administration), as approved
  or as used in the latest trial
- Stage in the indication and region, and the next stated milestone, each
  with its source

For each competitor, gather (depth varies by threat level):

**All competitors**:

- Mechanism of action (detailed)
- Development stage and timeline

**Landscape (once, not per competitor)**:

- What current SOC achieves, including the share of patients reaching
  treatment goals
- Unmet needs
- Approved and in-development combinations
- Why withdrawn or failed programs stopped

**Level 1–2 (marketed and late-stage)**:

- Efficacy with SPECIFIC NUMBERS (response rates, CI, p-values), with the
  population, line of therapy and comparator, for each pivotal trial
- Safety with INCIDENCE RATES (not just "common AEs")
- Dosing and route (dose, frequency, route of administration)
- Limitations and unmet needs
- Commercial context from public filings (if marketed)
- Head-to-head data (if available)

**Level 1 same-target**:

- How mechanism differs from subject asset
- Competitive threat assessment
- Timeline risk (who's ahead)

**Level 3–4 (early-stage)**:

- Mechanism differentiation
- Key differentiator if notable

## Stopping condition

- Subject asset: efficacy, safety and dosing and route researched, or those
  data confirmed not public
- Level 1 competitors: 100% researched with efficacy/safety data, or those
  data confirmed not public
- Level 2 competitors: ≥90% researched
- Level 3–4: At least identified with mechanism
- Or the budget in SKILL.md is reached. Then stop, record each competitor still
  short of its level under `gaps`, and go on to Phase 3 with
  `current_phase="synthesis"`, gaps and all. A map with stated gaps is worth
  more than research with no map
- No placeholder text (TBD, Unknown) for Level 1–2 efficacy/safety. Write
  "Not publicly available" only after checking the canonical source AND
  running at least one search aimed at disproving it, as the anti-fabrication
  protocol and Absence_Claims in `00-research-standards.md` require. For trial
  results, ClinicalTrials.gov often has none posted when a paper or abstract
  exists, so search PubMed, conference abstracts and sponsor press releases
  too. Only then does it count as researched, not as a gap

## Approach

If a subagent tool is available, use it for parallel research; running the same
research yourself is the fallback for when none exists. How you organize the work is up to you — by
category, by threat level, by data source, or however makes sense for this
landscape.

When spawning subagents:

- Give each one the content of `references/00-research-standards.md`
- Pass the ACTUAL list of competitors to research (not placeholders) and the
  subject asset profile, and give one subagent the subject asset itself
- Have them end each file with an `## Anomalies` section holding their
  `anomaly_flags`, and list any PDFs worth downloading
- Tell them which sources to use (see below)
- Have them write findings to markdown files in `<workdir>/waypoints/`
  (e.g. `research-level1-[target].md`). Without subagents, write the same files
  yourself
- Spawn multiple at once for parallel execution where the tooling allows

## Sources

- ChEMBL: Drug details, mechanism, target information
- Trial registry: Trial design, endpoints, results
- FDA documents (web search on accessdata.fda.gov, then fetch): Approved
  drug labels, safety information
- PubMed: Published efficacy and safety data
- Web search: Gap filling, conference data, recent news
- Licensed data, where the user has it: Pipeline and competitor data

## Outputs

1. Complete the research, including any subagents
2. Read the research files and consolidate into
   `waypoints/findings.json` (schema in `waypoint-schemas.md`)
   and carry every quote, source and anomaly across. Handle any PDFs that
   subagents listed, following Download_Safety
3. Check coverage — if Level 1 or 2 is short of its coverage target and the
   budget allows, run targeted searches
4. **Checkpoint with user** before proceeding to Phase 3
5. Once the user continues, update `waypoints/progress.json`:
   `current_phase="synthesis"`, with any gaps recorded. The user's answer
   decides, even if gaps remain. On an unattended run, stay in `"research"`
   only while Level 1 is under 100% or Level 2 under 90% and the budget allows.
   On any run, once the budget is reached, show the summary and move to
   `"synthesis"` without waiting, with the gaps recorded
