# Phase 3 — Synthesis

## When

`current_phase == "synthesis"`.

## Objective

Transform research findings into a well-organized competitive map. The
output opens with what the landscape means for the subject asset and sets the
main rivals against it. The rest is a reference document, dense with facts
and written to be read through.

## Output format

**Headed sections of prose and tables**

Write the map as paragraphs under headings, with tables for figures that are read side by side. A paragraph
can say why one fact matters for the next. A stack of bullets can't.

- Paragraphs carry the analysis: the bottom line, the standard of care, each Level 1 or 2 competitor
  (apart from minor standard-of-care drugs), and competitive dynamics. These sections hold no lists. Where
  several points belong together, write them as sentences and say how they connect.
- Tables carry comparisons across drugs: stage, efficacy, safety, dosing, timing.
- Cite in tables as in prose: each figure in a cell carries its own source link.
- Bullets appear in three places only: the "Other programs" lists, Gaps and Sources. Keep each one to one
  or two sentences, and don't nest them.
- Don't split one drug's description into labelled parts ("Efficacy:", "Safety:", "Limitations:"), whether
  as bullets or as one-line paragraphs.
- Check this after writing, as step 4 under Outputs says.

```markdown
# [Asset Name] ([Company]): [Stage] [Mechanism] for [Indication]

**As of**: [`researched_on` from findings.json]. A research aid built from the cited sources. It isn't investment, medical or regulatory advice. [If the indication was assumed and not given, say so here.]

## Bottom line
[One or two short paragraphs, about 150 words in all, each statement resting on evidence given further down:
where the subject asset sits in the landscape; the two or three most direct threats and why;
who reaches the market first, and when; which patients remain open; what would change this picture.
This is a reading of the evidence. It isn't a recommendation to invest, license or prescribe.]

## Main rivals against [Asset Name]
[One table. A row for the subject asset, from `subject_asset` in findings.json, then one for each Level 1
competitor: approved drugs first, then the rest by stage, latest first. If the usual first-line treatment
is at Level 2, and so not in this table, add one row for it straight after the subject asset's row, labelled
"Usual first treatment", with figures from findings.json. Use one row even if there are several options,
and name the others in it. It stays at Level 2, and other Level 2 drugs stay out of the table. Two groups
of Level 1 programs get one row each instead of their own, placed by the latest stage in the group:
same-target programs that haven't reached Phase 2, and programs confined to one country outside the US and
EU, under review or in trials there only, and approved nowhere for the indication. A program under FDA or
EMA review, or in trials in the US or EU, keeps its own row and paragraph. A group's row names every
program in it with its company and stage; their cited figures go in the Pipeline table.
Columns: stage in the indication (with region) and next milestone; efficacy on the endpoint
that matters, with trial and population; safety; dosing and route; timing against the subject asset:
ahead of, level with or behind it in development, on stage and stated milestones. Take the last column
from `timeline` in findings.json. It places drugs by development timing only, never by efficacy or
safety: follow "Comparing across trials" below. Write "Not publicly available" in a cell only where
findings.json does.]

## Standard of Care Context
[One or two paragraphs: what does current SOC achieve? What % reach treatment goals? Key unmet needs?]

## [Category 1 - e.g., "First-Line Therapies" or "EGFR-mutant"]
[One or two sentences on what this category means for the subject asset. With three or more Level 2 drugs
that get a paragraph, then a table of those: drug, class and company; stage; key figure, with trial and
population; what sets it apart. Source links in the cells.]

### [Drug Name] (Generic), [Drug Class], [Company]
[Levels 1 and 2, one paragraph each, apart from minor standard-of-care drugs and the two groups that share a
row in the Main rivals table, which get one paragraph per group naming every program with its company and
stage: Mechanism sentence. Key efficacy and safety, following "Where the figures go" below. Major
limitations. Last, how it compares with the subject asset. Source links inline.]

### Other [Category 1] programs
- [Minor standard-of-care drugs, as defined below, and any marketed drug at Level 3 or 4. One bullet each, one
  or two sentences: Drug Name (Company), mechanism, and the one point that matters. Source links inline.
  Level 3 and 4 programs still in development go in the Pipeline table instead. Leave this heading out if
  there are none.]

## [Category 2]
[Same shape]

## Adjacent Mechanisms
[Different targets competing for same patients. Same shape as the categories above.]

## Pipeline
[One table, latest stage first. Columns: drug and company; mechanism; stage; key data; timeline. A program
described above gets a row with its name and stage only, unless it is in a group row of the Main rivals
table: then its row carries its cited figures. Source links in the cells.]

## Withdrawn/Failed
[One table. Columns: drug and company; what happened and why; lesson for the subject asset. Source links in
the cells.]

## Competitive Dynamics
[A short paragraph on each of these three.]

**Temporal projection**: What will the landscape look like at subject asset's likely launch?

**Combination threats**: Multi-target approaches that could change competitive calculus

**Emerging threats**: Novel modalities or approaches

## Gaps
[What couldn't be found, verified or searched, and the anomaly flags that affect the reader: facts, sources and
competitors. Notes about the run itself (which tools or connectors were available, whether it was
unattended, what was or wasn't downloaded) go in `iteration_notes` in progress.json. Mention one here
only in two cases. Where it limits a stated fact, add a clause beside that fact. Where it limits how
completely competitors were searched, say which registries, regions or kinds of source weren't covered and
what the list may therefore miss. One flat list, with like gaps grouped into one bullet.]

## Sources
[Numbered sources: reference-list citations and licensed records only. Don't repeat sources already linked
inline. Leave the section out if there are none.]
```

## Organizational frameworks

Choose the framework based on how the disease is treated:

**By Line of Therapy** (chronic diseases with escalation: gout, RA):

- Organize: 1L → 2L → 3L → Pipeline
- Shows treatment ladder and where subject asset fits

**By Patient Segment** (oncology with biomarkers):

- Organize: EGFR-mutant, ALK-positive, KRAS G12C, etc.
- Competition occurs within segments

**By Mechanism Class** (rare disease, multiple approaches):

- Organize: Small molecule, mAb, gene therapy, etc.
- Compare approaches to same endpoint

Apply `references/04-writing-style.md`.

**Length**: as a guide, keep the map under about 3,500 words, not counting Sources. Don't drop a competitor
or a cited figure to get there. Save words by not repeating in a paragraph what a table already shows, by
keeping Level 3 and 4 programs and minor standard-of-care drugs to their one bullet or row, and by leaving out
background the reader already knows.

## Content requirements

**For each marketed competitor at Level 1 or 2** (one paragraph of 3-6 sentences):

1. Mechanism (1 sentence)
2. Efficacy with SPECIFIC NUMBERS (see "Where the figures go")
3. Safety with INCIDENCE RATES (see "Where the figures go")
4. Limitations (who can't use it, where it falls short)
5. Positioning (when physicians use it)

**Where the figures go**: if a drug has a row in the Main rivals table or a category table, don't repeat that
row's figures in its paragraph. Say what they mean for the subject asset, and add only figures that the row
leaves out, such as durability, a subgroup or another adverse event rate. If it has no such row, its
paragraph carries all the figures. A program in a group row of the Main rivals table is the exception: its
figures go in its Pipeline table row, not in the group's paragraph.

**Minor standard-of-care drugs** (one bullet of 1-2 sentences under "Other programs", in place of a paragraph
and a category table row; the usual first treatment also keeps its row in the Main rivals table): marketed
Level 2 drugs that are there only as baseline standard of care, such as older generics, and that the
subject asset is unlikely to be compared with or to replace. If unsure, write the paragraph.

**For each competitor at Level 3 or 4** (marketed: one bullet of 1-2 sentences; in development: one row in
the Pipeline table; withdrawn or failed: see below):

- Mechanism, stage, and the one point that matters

**For pipeline at Level 1 or 2** (one paragraph: 2-3 sentences late-stage, 1-2 early-stage, or its group's
paragraph if it is in a group row of the Main rivals table; every pipeline program also gets a row in the
Pipeline table):

- Mechanism, stage, key data, differentiation, timeline

**For withdrawn, at any level** (one row in the Withdrawn/Failed table, and no paragraph of its own):

- What happened, why, lessons for subject asset

**Comparing across trials**:

- Give every efficacy and safety figure with its trial, population, line of
  therapy and comparator
- Only a head-to-head trial supports saying that one drug outperforms
  another. Where the figures come from separate trials, say so, name the
  differences that matter (population, prior therapy, endpoint definition,
  length of follow-up) and don't rank the drugs on them. "Ahead of" or
  "behind" the subject asset refers to development timing, not to efficacy
  or safety

**Describe each program once**, in the section where it matters most. Elsewhere
refer to it by name, with only the point that section adds.

**Required sections**:

- Bottom line
- Main rivals against the subject asset, as one table
- SOC baseline context (what current treatment achieves)
- Adjacent targets (REQUIRED — different targets, same clinical outcome)
- Temporal projection (landscape at expected launch)
- Combination threat analysis
- Withdrawn or failed programs, with the lessons for the subject asset (say so
  if none were found)
- Gaps (say so if there are none)

## Citation rules

- Use inline markdown links: `[claim text](source_url)`
- Pull `source_url` directly from findings — do not fabricate URLs
- For licensed data, cite by number in the Sources list and say in the text
  that the figure is licensed data
- Link key claims: efficacy numbers, safety warnings, approval dates
- If a finding lacks a source, leave it out or state it in Gaps as unverified.
  Don't present it as fact
- Label launch timing and other projections as estimates, and say what they
  rest on. Only stated dates are facts

## Outputs

1. Read `waypoints/enumeration.json` and `waypoints/findings.json`
2. Determine organizational framework based on indication
3. Write `<workdir>/waypoints/competitive_map.md`
4. Search the written file for lines that start with a list marker: `-`, `*` or a number and a dot, each
   followed by a space. Lines that start with `**`, such as "As of", aren't bullets. Rewrite every bullet
   outside "Other programs", Gaps and Sources as sentences or a table row, then search again until none
   are left. Don't skip this step: first drafts usually have some
5. Update `waypoints/progress.json`, keeping the notes already in `iteration_notes`:
   ```json
   {
     "complete": true,
     "output_file": "competitive_map.md",
     "current_phase": "synthesis",
     "iteration_notes": "[the notes so far, with this phase's added]"
   }
   ```
6. Send the report path and a one-paragraph headline to the user. If the user
   asked for the map itself as the reply, send the file's text word for word
   instead. Don't reformat it, and don't break its paragraphs into lists. If the user
   asks for changes, set `complete` back to false until they're written
