# Writing Style

Write in the style of an industry-trained analyst presenting the facts clearly and completely.

Lead each section with the finding, give exact figures with their comparator and population, say plainly what is unknown, and put comparisons in tables.

# Citation Standards

## Inline Citation Format

**Use inline markdown links for all factual claims:**

```markdown
[descriptive claim text](source_url)
```

**Examples:**
- "[Drug] achieved [X% responder rate vs Y% on placebo](https://pubmed.ncbi.nlm.nih.gov/<PMID>/)"
- "Phase 3 [[TRIAL] trial (<NCT ID>)](https://clinicaltrials.gov/study/<NCT ID>)"

**One claim per link:** each number, date or status carries the link of the source
that states it, and the linked words say no more than that source does. When a
sentence combines facts from several sources, link each fact separately. Write
an inference or calculation of your own as your own ("this implies…", "by our
arithmetic…"), outside the link and not straight after it.

## When to Use Inline Links vs Reference Lists

**Prefer inline markdown links** for:
- Quantitative data that readers may want to verify immediately
- Clinical trial results and endpoints
- Regulatory approvals and dates
- Competitive claims about stage, timing, efficacy

**Use numbered reference lists [1], [2]** only when:
- The same source is cited 5+ times (define once, reference by number)
- Citing multiple sources for a single claim
- The URL is excessively long (>150 characters) and would break reading flow
- The source is a licensed database record with no public URL (list the database name, record ID and access date in Sources, and say in the text that the figure is licensed data)

## URL Best Practices

**Link specificity:**
- ClinicalTrials.gov: Link directly to study page with NCT number
  - Good: `https://clinicaltrials.gov/study/<NCT ID>`
  - Bad: `https://clinicaltrials.gov` (homepage)

- PubMed: Use PubMed ID link format
  - Good: `https://pubmed.ncbi.nlm.nih.gov/<PMID>/`
  - Avoid: DOI redirects when PubMed ID available

- Company materials: Link to specific press release or presentation
  - Good: `https://www.company.example/news/company-announces-phase-3-results`
  - Bad: `https://www.company.example` (requires navigation)

- Patents: Use Google Patents for accessibility
  - Good: `https://patents.google.com/patent/<publication number>`
  - Alternative: USPTO link if needed for official text

## Citation Discipline: When to Cite

**ALWAYS cite (with inline link):**
- Quantitative data (patient numbers, efficacy metrics)
- Clinical endpoints and results (response rates, mean changes, p-values)
- Development status (who's developing what, at what stage)
- Publicly reported sales and market share
- Dates and timelines (approval years, trial completion estimates)
- Patent numbers and expiry dates
- Safety data (adverse event rates, discontinuation rates, black box warnings)

**DON'T cite:**
- General medical knowledge (e.g., "Phase 3 trials are larger than Phase 2")
- Your own analytical interpretations
- Mathematical calculations you perform from cited data (cite the inputs, not the calculation)

## Citation Quality Hierarchy

Follow the source priority in `00-research-standards.md`, so research and writing resolve conflicts the same way.

## Handling Conflicting Sources

When sources disagree, cite both and explain:

```markdown
The press release reports [200 patients](source1), while ClinicalTrials.gov shows [180 enrolled](source2).
The registry figure of 180 is used.
```

## Clinical Trial Citations

**Format for trial references:**
- Include NCT number as a clickable link
- Add trial name/acronym if available
- Example: "Phase 3 [[TRIAL] trial (<NCT ID>)](https://clinicaltrials.gov/study/<NCT ID>)"

**When citing trial results:**
- Link to publication if published
- Link to ClinicalTrials.gov if results posted there
- Link to company press release if that's the only source
- Example: "[[TRIAL] trial](https://pubmed.ncbi.nlm.nih.gov/<PMID>/) showed an X% responder rate vs Y% on placebo"

## Quality Checks Before Finalizing

Before submitting your analysis, verify:

- [ ] Every quantitative claim is cited to its specific source (not a homepage), inline or by reference number
- [ ] Every therapy in development has stage + trial ID cited
- [ ] All approval dates and timelines are cited
- [ ] Clinical endpoints and efficacy data link to trials or publications
- [ ] URLs are specific (not homepages) and functional
- [ ] Conflicting sources are acknowledged and resolved

## Common Citation Mistakes to Avoid

**DON'T:**
- "Studies show..." (which studies? cite them)
- "Drug X is in Phase 3" (link to trial registry)
- "The drug was approved in 2023" (link to FDA announcement or label)
- Citing Wikipedia, discussion boards, or unreliable sources
- Backfilling citations after writing (cite as you write)

**DO:**
- "[Drug X's Phase 3 trial (NCT#####)](url) enrolled 200 patients"
- "[FDA approved the drug in June 2023](url) for adult patients"
- Add citations immediately when you extract information from sources
