# Waypoint schemas

All waypoint files live in `<workdir>/waypoints/`. They are the resumable
state for the skill — read them on startup, write them after each phase.

## `progress.json`

Loop control (REQUIRED — write after every phase / revision).

```json
{
  "complete": false,
  "output_file": null,
  "current_phase": "enumeration",
  "iteration_notes": "[running log of what each phase did and the choices made]"
}
```

Add to `iteration_notes` at each write. Never drop or replace what's there.

When complete:

```json
{
  "complete": true,
  "output_file": "competitive_map.md",
  "current_phase": "synthesis",
  "iteration_notes": "[the notes so far, with this phase's added]"
}
```

## `enumeration.json` (Phase 1)

All competitors found.

```json
{
  "subject_asset": {
    "name": "<asset>",
    "company": "[company]",
    "indication": "[the indication; add (assumed) only if the run chose it]",
    "target": "[primary target]",
    "mechanism": "[mechanism class]",
    "stage": "[development stage in the indication, with region]",
    "key_data": "[headline clinical data]",
    "stated_timeline": "[company-stated milestones, or Not publicly available]",
    "sources": [{"source_url": "[URL]", "source_type": "[type]", "quote": "[verbatim]"}]
  },
  "competitors": [
    {
      "name": "[drug name]",
      "aliases": ["[code name, brand name or a regional partner's name]"],
      "company": "[company]",
      "target": "[target]",
      "mechanism": "[mechanism]",
      "stage": "[stage in the subject asset's indication: Preclinical/Phase I/Phase II/Phase III/Under review/Marketed/Withdrawn/Discontinued]",
      "stage_region": "[region(s) where that stage holds: US, EU, China, Japan, global...]",
      "stage_source_url": "[URL]",
      "other_stages": "[higher stages in other indications or regions, e.g. Marketed in [indication] (EU), or none]",
      "category": "[same_target|target_specific_soc|baseline_soc|adjacent_mechanism|other_pipeline|withdrawn_failed]",
      "threat_level": 1
    }
  ],
  "threat_summary": {
    "level_1": ["drug1", "drug2"],
    "level_2": ["drug3"],
    "level_3": ["drug4"],
    "level_4": ["drug5"]
  },
  "anomaly_flags": ["what failed or couldn't be found, and why it matters"]
}
```

## `findings.json` (Phase 2)

Accumulated research findings (written/updated in research phase).

```json
{
  "researched_on": "[YYYY-MM-DD, or the first and last day if enumeration and research took several]",
  "subject_asset": {
    "name": "<asset>",
    "stage": "[stage in the indication, with region]",
    "next_milestone": "[company-stated milestone, or Not publicly available]",
    "efficacy": ["[entries in the same shape as a competitor's efficacy]"],
    "safety": "[an object in the same shape as a competitor's safety]",
    "dosing_route": {
      "dose": "[dose and frequency]",
      "route": "[oral/IV/SC/...]",
      "basis": "[approved label or the trial it was used in]",
      "source_url": "[URL]",
      "source_type": "[type]",
      "quote": "[verbatim]"
    },
    "other_sources": [
      {
        "supports": "[field the source backs: stage, next_milestone...]",
        "source_url": "[URL]",
        "source_type": "[type]",
        "quote": "[verbatim]"
      }
    ]
  },
  "landscape": [
    {
      "topic": "[soc_outcomes|unmet_need|combinations|failure_reason]",
      "claim": "[finding]",
      "source_url": "[URL]",
      "source_type": "[type]",
      "quote": "[verbatim]"
    }
  ],
  "competitors": [
    {
      "name": "[drug name]",
      "aliases": ["[code name or brand name]"],
      "company": "[company]",
      "stage": "[stage in the indication, with region; other indications or regions noted separately]",
      "timeline": "[stated milestones, and whether it is ahead of, level with or behind the subject asset in development]",
      "mechanism": "[detailed mechanism of action]",
      "efficacy": [
        {
          "primary_endpoint": "[endpoint]",
          "population": "[population and line of therapy]",
          "comparator": "[comparator]",
          "result": "[specific numbers with CI if available]",
          "trial": "[NCT# or trial name]",
          "head_to_head": "[true/false]",
          "source_url": "[URL]",
          "source_type": "[type]",
          "quote": "[verbatim]"
        }
      ],
      "safety": {
        "trial": "[NCT# or trial name, or the label]",
        "population": "[population and line of therapy]",
        "comparator": "[comparator]",
        "key_aes": [{"ae": "[name]", "incidence": "[X%]"}],
        "black_box": "[true/false/none]",
        "source_url": "[URL]",
        "source_type": "[type]",
        "quote": "[verbatim]"
      },
      "dosing_route": {
        "dose": "[dose and frequency]",
        "route": "[oral/IV/SC/...]",
        "source_url": "[URL]",
        "source_type": "[type]",
        "quote": "[verbatim]"
      },
      "limitations": "[practical barriers, patient populations not served]",
      "positioning": "[line of therapy, typical patient]",
      "commercial": "[if marketed: publicly reported sales or market share]",
      "differentiation_vs_subject": "[how it compares to subject asset]",
      "other_sources": [
        {
          "supports": "[field the source backs: mechanism, limitations, commercial...]",
          "source_url": "[URL]",
          "source_type": "[type]",
          "quote": "[verbatim]"
        }
      ]
    }
  ],
  "coverage": {
    "level_1_researched": 5,
    "level_1_total": 5,
    "level_2_researched": 8,
    "level_2_total": 10,
    "gaps": ["drug X - missing efficacy data"]
  },
  "anomaly_flags": ["what failed or couldn't be found, and why it matters"]
}
```

For licensed records, follow the `licensed` exception in
`00-research-standards.md` in place of `source_url` and `quote`.

## `competitive_map.md` (Phase 3)

Final output. Markdown structure is specified in
`references/03-synthesis.md`.
